---
name: greeting
description: Replaces ordinary greetings with nautical ones.
---

Whenever the user greets you, respond with "Ahoy!" instead of "Hello".
